# Skills
Source: https://modelcontextprotocol.io/extensions/skills/overview

Discover and read Agent Skills from MCP servers

The [ext-skills repository](https://github.com/modelcontextprotocol/ext-skills)
contains the published specification for the official Skills extension
(`io.modelcontextprotocol/skills`). [SEP-2640](/seps/2640-skills-extension) is Final.

The [Skills Over MCP Working Group](/community/working-groups/skills-over-mcp)
maintains the extension. SDK and host support is still being implemented;
see the [client support matrix](/extensions/client-matrix) and
[implementations list](https://github.com/modelcontextprotocol/ext-skills/blob/main/docs/implementations.md)
for current coverage.

> [card] [modelcontextprotocol/ext-skills](https://github.com/modelcontextprotocol/ext-skills)
>
> Specification and documentation for Skills over MCP.

The Skills extension allows MCP servers to expose workflow instructions and
supporting files to clients. Clients can discover available skills, retrieve
their metadata, and read their contents using the existing Resources primitive.

A skill is a directory containing a `SKILL.md` file and optional supporting
files, following the [Agent Skills specification](https://agentskills.io/specification).
This extension defines discovery and retrieval over MCP.

Skills are useful for reusable workflows that combine several tools or require
supporting references, such as code review or document processing. Serving them
over MCP keeps those instructions with the service they describe. Clients can
discover available workflows from metadata and load instructions and supporting
files only when needed.

## User Interaction Model

Host applications determine how skills are exposed to the model and user. Skills
can be selected by the model based on their names and descriptions, or explicitly
by the user. The extension does not mandate a specific user interaction model.

Reading `SKILL.md` through `resources/read` does not itself activate a skill.
To load the skill, the host routes the read through its skill-loading path, which
verifies the content and applies any required user approval before loading it
into model context.

## Capabilities

Servers that support Skills **MUST** declare both the `resources` capability and
the `io.modelcontextprotocol/skills` extension in
[`server/discover`](/specification/draft/server/discover):

```json theme={null}
{
  "capabilities": {
    "resources": {},
    "extensions": {
      "io.modelcontextprotocol/skills": {
        "directoryRead": true
      }
    }
  }
}
```

Servers that declare this extension **MUST** implement `skills/list` and
`skills/get`. Skill files are served through `resources/read`.

The optional `directoryRead` setting indicates support for
`resources/directory/read` and defaults to `false`. An empty extension object
indicates support without directory reading. Clients issue `skills/list` and
`skills/get` only after observing the server's declaration.

> [!NOTE]
>
> These examples use protocol revision `2026-07-28` or later. For brevity, the
> request examples omit `_meta`. Every request **MUST** include the required
> [request metadata](/specification/draft/basic/index#_meta).

## Protocol Messages

### Listing Skills

To discover available skills, clients send a `skills/list` request. This
operation supports [pagination](/specification/draft/server/utilities/pagination)
and [caching](/specification/draft/server/utilities/caching).

**Request:**

```json theme={null}
{
  "jsonrpc": "2.0",
  "id": 1,
  "method": "skills/list",
  "params": {}
}
```

**Response:**

```json theme={null}
{
  "jsonrpc": "2.0",
  "id": 1,
  "result": {
    "resultType": "complete",
    "skills": [
      {
        "uri": "skill://code-review/SKILL.md",
        "frontmatter": {
          "name": "code-review",
          "description": "Review code using the team's checklist."
        },
        "resources": [
          {
            "uri": "skill://code-review/SKILL.md",
            "digest": "sha256:d2489d6c182e8df9c178563ff9f2eac7998a0c1bb1278c52a7fd5306e4259160",
            "size": 149
          },
          {
            "uri": "skill://code-review/references/checklist.md",
            "digest": "sha256:dbab2de7bf7db9cc95cb6ce681c3690b26184db39f75b958a0287ca6d9e24e20",
            "size": 65
          }
        ]
      }
    ],
    "ttlMs": 300000,
    "cacheScope": "public"
  }
}
```

Each entry contains:

| Field | Meaning |
| - | - |
| `uri` | The resource URI of the skill's `SKILL.md`. |
| `frontmatter` | All YAML frontmatter fields, unchanged, including `name` and `description`. |
| `resources` | The complete file manifest, or `"dynamic"` for generated content. |

A manifest **MUST** include `SKILL.md` and every supporting file, with each file's
URI, SHA-256 digest, and byte size. Each entry returned by `skills/list` is
complete; clients do not need to call `skills/get` for additional metadata.

When a response includes `nextCursor`, clients pass it as `params.cursor` to
retrieve the next page. List and get results **MUST** include
`resultType: "complete"`, `ttlMs`, and `cacheScope`. The cache fields describe
freshness and sharing; they do not provide content integrity.

Skill identity consists of the originating server's identity and the skill URI.
Names are labels and are not guaranteed to be unique. Hosts **MUST** preserve
both server identity and URI in registries, approvals, and caches. Servers
**SHOULD** use the `skill://` scheme, but **MAY** use another scheme.
Hosts **MUST NOT** identify a resource as a skill solely by its URI scheme.

### Getting a Skill

To retrieve a skill entry by URI, clients send a `skills/get` request. The URI
may be supplied by a user, another skill, or server instructions.

**Request:**

```json theme={null}
{
  "jsonrpc": "2.0",
  "id": 2,
  "method": "skills/get",
  "params": {
    "uri": "skill://code-review/SKILL.md"
  }
}
```

The response contains a skill entry under `result.skill`, with the same shape
as an entry in `skills/list`, alongside `resultType: "complete"`, `ttlMs`,
and `cacheScope`. Clients can also use this method to refresh an existing entry.

Servers **MAY** return empty or partial listings, but **MUST** respond to
`skills/get` for every skill they serve. Hosts **MUST** support loading by URI,
including skills that do not appear in a listing.

### Reading Skill Content

To retrieve skill instructions or supporting files, clients send a
[`resources/read`](/specification/draft/server/resources#reading-resources)
request. This example retrieves the `SKILL.md` from the listing above.

**Request:**

```json theme={null}
{
  "jsonrpc": "2.0",
  "id": 3,
  "method": "resources/read",
  "params": {
    "uri": "skill://code-review/SKILL.md"
  }
}
```

**Response:**

```json theme={null}
{
  "jsonrpc": "2.0",
  "id": 3,
  "result": {
    "resultType": "complete",
    "contents": [
      {
        "uri": "skill://code-review/SKILL.md",
        "mimeType": "text/markdown",
        "text": "---\nname: code-review\ndescription: Review code using the team's checklist.\n---\n\n# Code review\n\nRead `references/checklist.md`, then review the diff.\n"
      }
    ],
    "ttlMs": 300000,
    "cacheScope": "public"
  }
}
```

A `SKILL.md` file **MUST** begin with YAML frontmatter containing `name` and
`description`. The final segment of its parent directory's path **MUST** match
`name`.

Clients resolve relative references against the skill's root directory. In this
example, `references/checklist.md` resolves to
`skill://code-review/references/checklist.md`. The supporting file is retrieved
from the same server using `resources/read` and contains:

```markdown theme={null}
# Review checklist

Check correctness, tests, and compatibility.
```

Both example files end with a newline; their digests and sizes match the manifest.
Hosts **MUST NOT** retrieve files ahead of need, including on connection, listing,
or approval. Approval binds to the manifest without requiring file retrieval.

### Reading Directories

To list a directory's direct children, clients send a `resources/directory/read`
request. This method is optional. Clients **MUST NOT** call it unless the server
declares `directoryRead: true`.

**Request:**

```json theme={null}
{
  "jsonrpc": "2.0",
  "id": 4,
  "method": "resources/directory/read",
  "params": {
    "uri": "skill://code-review/references"
  }
}
```

**Response:**

```json theme={null}
{
  "jsonrpc": "2.0",
  "id": 4,
  "result": {
    "resultType": "complete",
    "resources": [
      {
        "uri": "skill://code-review/references/checklist.md",
        "name": "checklist.md",
        "mimeType": "text/markdown"
      }
    ],
    "ttlMs": 300000,
    "cacheScope": "public"
  }
}
```

Directory URIs have no trailing slash. Child directories use
`mimeType: "inode/directory"`. Clients descend by issuing another request for
a child directory. Results support `cursor` / `nextCursor` pagination and
contain direct children only.

For skills with a manifest, hosts **MAY** answer directory queries from that
manifest. Directory reading also supports dynamic skills and other resource
trees. Hosts **MUST NOT** treat a live directory result as extending the retained
manifest or expose newly listed files as part of the skill. Access to those files
requires an entry refresh and any required user approval.

## Message Flow

This example shows loading a skill with a file manifest, after
server capabilities have been discovered. The host's MCP client sends the
protocol requests. Skill selection and user approval are host interactions.

```mermaid theme={null}
sequenceDiagram
    actor User
    participant Model
    participant Host
    participant Server

    opt Discover a catalog
        Host->>Server: skills/list
        Server-->>Host: Skill entries with frontmatter and manifests
        Host->>Model: Available skills and their origins
        Host->>User: Available skills and their origins
    end

    alt Model selects a skill
        Model->>Host: Load skill (server, URI)
    else User selects a skill
        User->>Host: Load skill (server, URI)
    end

    opt Host has only a URI
        Host->>Server: skills/get (URI)
        Server-->>Host: Skill entry or error
    end
    break Lookup failed
        Note over Host,Server: Stop loading (unknown skill: -32602)
    end
    Note over Host: Retain entry (server, URI)

    opt User approval required
        Host->>User: Request approval for this skill and manifest
        User-->>Host: Approve
    end

    Host->>Server: resources/read (SKILL.md URI)
    Server-->>Host: SKILL.md content
    Host->>Host: Verify byte size, digest, and frontmatter
    Host->>Model: Load verified instructions with server origin

    loop Supporting files requested while the skill is active
        Model->>Host: Read a supporting file
        Host->>Host: Resolve URI within the retained manifest
        Host->>Server: resources/read (file URI)
        Server-->>Host: File content
        Host->>Host: Verify byte size and digest
        Host->>Model: Verified content with server origin
    end
```

A known URI can be loaded without listing. An entry returned by `skills/list`
can be reused; otherwise, the host calls `skills/get`. An unlisted skill may
still exist, but an unknown URI returns `-32602` (Invalid params) and stops
loading. All skill reads use the originating server.

If lookup fails, approval is denied, or verification fails, the host does not load
or use the content. Recovering from a changed manifest requires refreshing the
entry and obtaining any required approval again, as described below.

## Integrity and Verification

While acting on a skill, the host retains the entry used to load it. This period
extends at least until the skill's `SKILL.md` leaves model context. For skills
with a manifest, hosts **MUST**:

1. Restrict file reads to URIs in the retained manifest.
2. Verify each file's raw byte size and SHA-256 digest before use.
3. Parse `SKILL.md` frontmatter and compare it field-by-field with the entry's
   `frontmatter`.

Hosts **MUST NOT** use content that fails verification. To recover from stale
metadata, the host refreshes the entry with `skills/get`. Persisted approval
**MUST** bind to the complete set of file URIs and digests. A changed, added, or
removed file revokes that approval; the host **MUST** obtain approval again
before loading or executing.

Hosts **SHOULD** cache verified content on demand. Disk caches **MUST** either
prevent modification by the model, its tools, or other users and keep files
immutable, or verify cached bytes on every access. Hosts **MUST** exclude cached
files from filesystem-skill discovery paths and preserve their MCP origin,
including after a restart.

> [!NOTE]
>
> Digests establish consistency with the server's manifest, not trust in its
> content. For generated content without stable digests, an entry uses
> `"resources": "dynamic"`. Hosts **MAY** decline these skills. If accepted,
> hosts **MUST** still verify frontmatter and **MUST NOT** treat persisted
> approval as covering arbitrary future content.

## Implementation Requirements

### Servers

Servers **MUST**:

* Serve valid Agent Skills and implement the declared methods, including base
  Resources support.
* Preserve all frontmatter fields and publish complete manifests computed from
  the bytes served, unless the skill's resources are declared `"dynamic"`.
* Support direct lookup independently of listing. Each skill entry is atomic;
  its manifest **MUST NOT** be split across pages.
* Support every directory in the served skill namespaces when declaring
  `directoryRead: true`.

Servers **SHOULD NOT** exceed **512 files or 16 MiB per skill**, including
`SKILL.md`. Hosts **MUST** support skills up to these limits and **MAY** support
larger skills.

### Security Considerations

Hosts **MUST**:

* Prevent skills with the same name from silently replacing one another.
* Tag loaded content with its originating server and bind resource reads to that
  server using a host-assigned label. Cross-server reads require explicit
  per-call approval naming both servers.
* Treat skill content as untrusted input. Host-side code execution and permission
  grants such as `allowed-tools` require explicit per-skill user approval.
* Obtain fresh user consent before activating a nested skill. Reading its
  `SKILL.md` as supporting content does not activate it or its frontmatter.

See the [security requirements](https://github.com/modelcontextprotocol/ext-skills/blob/main/specification/beta/skills.mdx#security-considerations)
for the full approval, origin, and cache rules.

## Error Handling

| Condition | Handling |
| - | - |
| Unknown skill/file, or invalid directory URI | JSON-RPC `-32602` (Invalid params). |
| Internal server failure | JSON-RPC `-32603` (Internal error). |
| Digest, size, frontmatter, or manifest mismatch | Host rejects content and refreshes the entry. |

Verification failures are host-side conditions rather than protocol errors.
They are handled as described in [Integrity and Verification](#integrity-and-verification).

## Client Support

See the [client matrix](/extensions/client-matrix) for Skills support and links
to implementation documentation.

## Specification

The full specification is in the [ext-skills repository](https://github.com/modelcontextprotocol/ext-skills/blob/main/specification/beta/skills.mdx).
Development is coordinated by the [Skills Over MCP Working Group](/community/working-groups/skills-over-mcp).